<!-- Copyright 2026 Anthropic PBC -->
<!-- SPDX-License-Identifier: Apache-2.0 -->

# cma-test — "launch your managed agent" skill

## What this project is
A Claude Code **skill** (`launch-your-agent`) that helps a **technical founder** build whatever they want on **Claude Managed Agents (CMA)** — an internal worker, a piece of their product, a customer-facing agent; recurring or one-off: interview → build kit → launch → eval → iterate → scheduled deployment (when it should run on a clock). General-purpose, not a workshop — no clock/"hour" framing, no "recurring task" requirement; the spine is an iterative lens (scope a v0, launch and grade it, layer upgrades as v1/v2 via NEXT-DIRECTIONS).

## Repo map (state as of 2026-06-15)
| Path | What it is |
|---|---|
| `cma-primitives.md` | Full inventory of CMA primitives/limits from the live docs (incl. **scheduled deployments** at `/managed-agents/scheduled-deployments`) |
| `.claude/skills/launch-your-agent/references/examples-bank.md` | **Sourced-only** archetypes (each traced to an official cookbook/doc), production proof-point links, §5 = other-ideas backlog |
| `ui/agent-overview-example.html` + `ui/overview.css` + `ui/build-sheet.example.json` | The overview page example (live-schema dashboard, kept identical to the skill's `overview-template.html` + `overview.css`) + example build sheet — open locally in a browser |
| `.claude/skills/launch-your-agent/` | **The skill**: SKILL.md (4 phases) + references/ (interview, cma-api, examples-bank, overview-template + overview.css, build-sheet example). Also installed at `~/.claude/skills/launch-your-agent/` for testing — keep both copies in sync (repo is the source of truth). |
| `.claude/skills/wrap-up/` | **Companion skill** `/wrap-up`: owns the close-out / status check for a built agent (overview refresh, primitives recap, run log, tailored extensions, hygiene sweep). Reuses launch-your-agent's references via `../launch-your-agent/references/`. Installed at `~/.claude/skills/wrap-up/`. launch-your-agent's Phase 4 invokes it. |

## Key decisions
- Audience: technical founder, self-directed, inside Claude Code. Show the machinery (curl/`ant`), don't hide it.
- **Build what they need, scoped into versions** (not "defaults until earned"): starting point is one agent, **Opus-class by default** (Sonnet when speed/cost matters more for the use case), full toolset, cloud env, **Outcome kickoff** (`user.define_outcome`, max_iterations 3), drafts-only — but any primitive (connector, memory, custom tool/skill, schedule) goes in v0 if the core job needs it and it's wireable now; everything else is laid out as numbered v1/v2 increments in NEXT-DIRECTIONS.
- **Open light, boundaries in context**: the opening is a couple of warm sentences + 2–3 archetype examples + the open question — no version vocabulary, no boundaries block, no process talk. Caveats/guardrails are raised briefly at the moment they matter. After the founder's first answer, **let them explain** (one open follow-up) before any suggestions, reshaping, or AskUserQuestion menus. Then one cluster at a time, AskUserQuestion for enumerable choices, max one open-ended question per turn.
- **Don't undersell**: keep hard limits (sub-second latency, live phone calls) separate from defaults — building a UI on top of the agent is fine (that's the generated-interface extension, not a limitation); gated write-actions (`always_ask`, paper/sandbox variants) are possible even in v0 if the founder wants them; drafts-first is the recommendation, not a "never".
- **No spend-limit step** — the iteration bound (`max_iterations: 3`) is the only quiet cost default; mention runs cost cents, nothing required in the Console.
- **Never stop to wait for the key — heads-up early, hand over late**: as soon as a credential is inevitable (API key, connector token/webhook), tell the founder where to get it (a "grab these while I stage" table rides with the brief) so they fetch in parallel; stage everything keyless meanwhile. Easiest handover: **check the shell env first** (many founders will already have it exported — skip the ask if so); otherwise pre-create `my-agent/.env` (chmod 600, gitignored) and the founder either pastes the key into it via its absolute path or exports it in their own terminal — whichever is quicker for them. Only hard rule: never into chat. Key that touches a transcript ⇒ rotate.
- **Connectors are named, not hidden — and mockable**: when delivery is asked for (email/Slack/etc.), state the guardrail (drafts-only + `always_ask` gate) and the connector route. Slack and email both take real setup (app/OAuth/webhook + vault), so the **default is mock-in-v0, wire-for-real in v1**; if the founder wants to wire it now, do it — pull the latest connector docs first. Don't underbuild: if the core job needs a connector (credential on hand) or a memory store, it goes in v0, not deferred reflexively. Mocking = outbox of schema-true payloads or stubbed custom tool — `references/mock-connectors.md` has the patterns + typical endpoint schemas — so v1 is just the swap to the real MCP server + vault.
- **Voice**: warm welcome, no clinical process talk, no time estimates or unverified durations; compact/dense messages with tables; consistent emoji shorthand for primitives (🤖 📦 🎯 ▶️ 🗓️ 🔌 🔐 🧠 🧪) used in the brief, at ✅ checkpoints, and in the recap; **primitives keep their real names** (Outcome not "definition of done", Deployment not "schedule", Vault, Memory store, Evals — overview cards renamed to match), each with a plain gloss on first use; our own process shorthand stays plain ("the plan / your agent's folder", not "build kit"); deferrals always tagged not-possible vs needs-credential vs out-of-scope; next steps said once at the wrap-up, plus 1–2 extensions tailored to their use case; pre-build read-back is a "CMA-shaped brief" (primitives table + v1/v2 section + eval table) approved via AskUserQuestion.
- **Next directions** (not "roadmap"/"guardrails"): whenever something doesn't belong in v0, Claude writes it to NEXT-DIRECTIONS.md *in the moment* with what/why-deferred/how, slotted into a numbered version (v1, v2, …) so it reads as planned releases — "not yet" always comes with "here's exactly how, in v1".
- **Celebratory close, owned by `/wrap-up`**: launch-your-agent's Phase 4 finalizes NEXT-DIRECTIONS then invokes `/wrap-up`. The close is a moment, not a checklist read-out: congratulate them on shipping a managed agent → overview page reopened → "here's what you built" (primitives recap table: primitive · what it is · what we set · live ID · which overview card shows it · unused → NEXT-DIRECTIONS, plus run log) → "here's what's next" (1–2 tailored extensions). Hygiene sweep runs quietly — fix silently, surface only what the founder must act on; **no cost notes** anywhere unless asked. Dashboard/recap always show the full model slug (e.g. `claude-opus-5-5`), never just "Opus-class".
- **Evals**: founder's real past cases = golden set; case 1 is the build input, rest held back; rubric is the per-run grader; no past cases ⇒ today's verified output is saved as case 1 at close; re-run evals before promoting a new agent version to the deployment.
- **Overview page is describe-only but styled as a live schema** (warm-light schematic: trigger → worker-in-environment → output & grading nodes, run-log lane, version rail — not doc cards; kept skimmable: no never-dos or audience prose on the page; Console still covers live observability). Styling lives in a sibling `overview.css` (linked, never inlined) that the skill copies once into `my-agent/`; the HTML is **written once and Edited in place** thereafter (any slot whose build-sheet field changed) and is the **closing interface**: reopened in the browser at the end with run log, verdicts, schedule, and Console links. A **generated interface** (graphical output, results viewer over the Files/Sessions API, or a way to interact with the agent — whatever suits the need) is a standard *tailored extension* offer — never a v0 default.
- **Scheduled deployments**: native (`POST /v1/deployments`, cron+timezone, manual `/run` test, explicit `-X POST`) — the Phase 4 finale **when the use case is actually recurring** (don't schedule one-off or event-driven agents just to have a finale). `initial_events` are replayed verbatim, so kickoff text must use relative dates, never literal ones.
- **Sourcing rule** for examples: only officially-grounded examples in the interview menu; our own ideas live in examples-bank §5 (other-ideas backlog).

## Testing the skill
- Trigger: `/launch-your-agent` (project or installed copy); `/wrap-up` for the close-out.
- **Run tests inside `test-runs/run-NN/`** (gitignored scratch space, safe to delete) so the generated `./my-agent/` folder doesn't pollute the repo root.
- During a test, log every friction point / missing instruction; fix SKILL.md + references in the **repo** copy, then re-sync to `~/.claude/skills/`.
- Test-run logs and outstanding follow-ups live in `CLAUDE.local.md` (untracked), not here.
