<!-- Copyright 2026 Anthropic PBC -->
<!-- SPDX-License-Identifier: Apache-2.0 -->

# Contributing

This is a lightweight-track reference release: it is not maintained and is not accepting external contributions (issues or pull requests). Feel free to fork it and adapt it under the terms of the [Apache 2.0 license](./LICENSE).
